Distribution and sharing
Chapter 05Skills make your MCP integration more complete. As users compare connectors, those with skills offer a faster path to value, giving you an edge over MCP-only alternatives.
Current distribution model (January 2026)
How individual users get skills
- Download the skill folder
- Zip the folder (if needed)
- Upload to Claude.ai via Settings > Capabilities > Skills
- Or place in Claude Code skills directory
Organization-level skills
- Admins can deploy skills workspace-wide (shipped December 18, 2025)
- Automatic updates
- Centralized management
An open standard
We've published Agent Skills (opens in new tab) as an open standard. Like MCP, we believe skills should be portable across tools and platforms - the same skill should work whether you're using Claude or other AI platforms. That said, some skills are designed to take full advantage of a specific platform's capabilities; authors can note this in the skill's compatibility field. We've been collaborating with members of the ecosystem on the standard, and we're excited by early adoption.
Using skills via API
For programmatic use cases - such as building applications, agents, or automated workflows that leverage skills - the API provides direct control over skill management and execution.
Key capabilities
/v1/skillsendpoint for listing and managing skills- Add skills to Messages API requests via the
container.skillsparameter - Version control and management through the Claude Console
- Works with the Claude Agent SDK for building custom agents
When to use skills via the API vs. Claude.ai
| Use Case | Best Surface |
|---|---|
| End users interacting with skills directly | Claude.ai / Claude Code |
| Manual testing and iteration during development | Claude.ai / Claude Code |
| Individual, ad-hoc workflows | Claude.ai / Claude Code |
| Applications using skills programmatically | API |
| Production deployments at scale | API |
| Automated pipelines and agent systems | API |
Note: Skills in the API require the Code Execution Tool beta, which provides the secure environment skills need to run.
For implementation details, see:
- Skills API Quickstart (opens in new tab)
- Create Custom skills (opens in new tab)
- Skills in the Agent SDK (opens in new tab)
Recommended approach today
Start by hosting your skill on GitHub with a public repo, clear README (for human visitors — this is separate from your skill folder, which should not contain a README.md), and example usage with screenshots. Then add a section to your MCP documentation that links to the skill, explains why using both together is valuable, and provides a quick-start guide.
- Host on GitHub
- Public repo for open-source skills
- Clear README with installation instructions
- Example usage and screenshots
- Document in your MCP repo
- Link to skills from MCP documentation
- Explain the value of using both together
- Provide quick-start guide
- Create an installation guide
## Installing the [Your Service] skill
1. Download the skill:
- Clone repo: `git clone https://github.com/yourcompany/skills`
- Or download ZIP from Releases
2. Install in Claude:
- Open Claude.ai > Settings > skills
- Click "Upload skill"
- Select the skill folder (zipped)
3. Enable the skill:
- Toggle on the [Your Service] skill
- Ensure your MCP server is connected
4. Test:
- Ask Claude: "Set up a new project in [Your Service]"Positioning your skill
How you describe your skill determines whether users understand its value and actually try it. When writing about your skill—in your README, documentation, or marketing - keep these principles in mind.
Focus on outcomes, not features
✅ Good:
"The ProjectHub skill enables teams to set up complete project workspaces in seconds — including pages, databases, and templates — instead of spending 30 minutes on manual setup."❌ Bad:
"The ProjectHub skill is a folder containing YAML frontmatter and Markdown instructions that calls our MCP server tools."Highlight the MCP + skills story
"Our MCP server gives Claude access to your Linear projects. Our skills teach Claude your team's sprint planning workflow. Together, they enable AI-powered project management."