Chapter 02

Fundamentals

Chapter 02
28 min remaining

What is a skill?

A skill is a folder containing:

  • SKILL.md (required): Instructions in Markdown with YAML frontmatter
  • scripts/ (optional): Executable code (Python, Bash, etc.)
  • references/ (optional): Documentation loaded as needed
  • assets/ (optional): Templates, fonts, icons used in output

Core design principles

Progressive disclosure

Skills use a three-level system:

  • First level (YAML frontmatter): Always loaded in Claude's system prompt. Provides just enough information for Claude to know when each skill should be used without loading all of it into context.
  • Second level (SKILL.md body): Loaded when Claude thinks the skill is relevant to the current task. Contains the full instructions and guidance.
  • Third level (Linked files): Additional files bundled within the skill directory that Claude can choose to navigate and discover only as needed.

This progressive disclosure minimizes token usage while maintaining specialized expertise.

Composability

Claude can load multiple skills simultaneously. Your skill should work well alongside others, not assume it's the only capability available.

Portability

Skills work identically across Claude.ai, Claude Code, and API. Create a skill once and it works across all surfaces without modification, provided the environment supports any dependencies the skill requires.

For MCP builders: Skills + Connectors

If you already have a working MCP server (opens in new tab), you've done the hard part. Skills are the knowledge layer on top - capturing the workflows and best practices you already know, so Claude can apply them consistently.

The kitchen analogy

MCP provides the professional kitchen: access to tools, ingredients, and equipment.

Skills provide the recipes: step-by-step instructions on how to create something valuable.

Together, they enable users to accomplish complex tasks without needing to figure out every step themselves.

How they work together:

How MCP and skills work together
MCP (Connectivity)Skills (Knowledge)
Connects Claude to your service (Notion, Asana, Linear, etc.)Teaches Claude how to use your service effectively
Provides real-time data access and tool invocationCaptures workflows and best practices
What Claude can doHow Claude should do it

Why this matters for your MCP users

Without skills

  • Users connect your MCP but don't know what to do next
  • Support tickets asking "how do I do X with your integration"
  • Each conversation starts from scratch
  • Inconsistent results because users prompt differently each time
  • Users blame your connector when the real issue is workflow guidance

With skills

  • Pre-built workflows activate automatically when needed
  • Consistent, reliable tool usage
  • Best practices embedded in every interaction
  • Lower learning curve for your integration