Chapter 06

Patterns and troubleshooting

Chapter 06
10 min remaining

These patterns emerged from skills created by early adopters and internal teams. They represent common approaches we've seen work well, not prescriptive templates.

Choosing your approach: problem-first vs. tool-first

Think of it like Home Depot. You might walk in with a problem - "I need to fix a kitchen cabinet" - and an employee points you to the right tools. Or you might pick out a new drill and ask how to use it for your specific job.

Skills work the same way:

  • Problem-first: "I need to set up a project workspace" → Your skill orchestrates the right MCP calls in the right sequence. Users describe outcomes; the skill handles the tools.
  • Tool-first: "I have Notion MCP connected" → Your skill teaches Claude the optimal workflows and best practices. Users have access; the skill provides expertise.

Most skills lean one direction. Knowing which framing fits your use case helps you choose the right pattern below.

Pattern 1: Sequential workflow orchestration

Use when: Your users need multi-step processes in a specific order.

Example structure

## Workflow: Onboard New Customer

### Step 1: Create Account
Call MCP tool: `create_customer`
Parameters: name, email, company

### Step 2: Setup Payment
Call MCP tool: `setup_payment_method`
Wait for: payment method verification

### Step 3: Create Subscription
Call MCP tool: `create_subscription`
Parameters: plan_id, customer_id (from Step 1)

### Step 4: Send Welcome Email
Call MCP tool: `send_email`
Template: welcome_email_template

Key techniques

  • Explicit step ordering
  • Dependencies between steps
  • Validation at each stage
  • Rollback instructions for failures

Pattern 2: Multi-MCP coordination

Use when: Workflows span multiple services.

Example: Design-to-development handoff

### Phase 1: Design Export (Figma MCP)
1. Export design assets from Figma
2. Generate design specifications
3. Create asset manifest

### Phase 2: Asset Storage (Drive MCP)
1. Create project folder in Drive
2. Upload all assets
3. Generate shareable links

### Phase 3: Task Creation (Linear MCP)
1. Create development tasks
2. Attach asset links to tasks
3. Assign to engineering team

### Phase 4: Notification (Slack MCP)
1. Post handoff summary to #engineering
2. Include asset links and task references

Key techniques

  • Clear phase separation
  • Data passing between MCPs
  • Validation before moving to next phase
  • Centralized error handling

Pattern 3: Iterative refinement

Use when: Output quality improves with iteration.

Example: Report generation

## Iterative Report Creation

### Initial Draft
1. Fetch data via MCP
2. Generate first draft report
3. Save to temporary file

### Quality Check
1. Run validation script: `scripts/check_report.py`
2. Identify issues:
   - Missing sections
   - Inconsistent formatting
   - Data validation errors

### Refinement Loop
1. Address each identified issue
2. Regenerate affected sections
3. Re-validate
4. Repeat until quality threshold met

### Finalization
1. Apply final formatting
2. Generate summary
3. Save final version

Key techniques

  • Explicit quality criteria
  • Iterative improvement
  • Validation scripts
  • Know when to stop iterating

Pattern 4: Context-aware tool selection

Use when: Same outcome, different tools depending on context.

Example: File storage

## Smart File Storage

### Decision Tree
1. Check file type and size
2. Determine best storage location:
   - Large files (>10MB): Use cloud storage MCP
   - Collaborative docs: Use Notion/Docs MCP
   - Code files: Use GitHub MCP
   - Temporary files: Use local storage

### Execute Storage
Based on decision:
- Call appropriate MCP tool
- Apply service-specific metadata
- Generate access link

### Provide Context to User
Explain why that storage was chosen

Key techniques

  • Clear decision criteria
  • Fallback options
  • Transparency about choices

Pattern 5: Domain-specific intelligence

Use when: Your skill adds specialized knowledge beyond tool access.

Example: Financial compliance

## Payment Processing with Compliance

### Before Processing (Compliance Check)
1. Fetch transaction details via MCP
2. Apply compliance rules:
   - Check sanctions lists
   - Verify jurisdiction allowances
   - Assess risk level
3. Document compliance decision

### Processing
IF compliance passed:
  - Call payment processing MCP tool
  - Apply appropriate fraud checks
  - Process transaction
ELSE:
  - Flag for review
  - Create compliance case

### Audit Trail
- Log all compliance checks
- Record processing decisions
- Generate audit report

Key techniques

  • Domain expertise embedded in logic
  • Compliance before action
  • Comprehensive documentation
  • Clear governance

Troubleshooting

Skill won't upload

Error: "Could not find SKILL.md in uploaded folder"

Cause: File not named exactly SKILL.md

Solution

  • Rename to SKILL.md (case-sensitive)
  • Verify with: ls -la should show SKILL.md

Error: "Invalid frontmatter"

Cause: YAML formatting issue

Common mistakes:

# Wrong - missing delimiters
name: my-skill
description: Does things

# Wrong - unclosed quotes
name: my-skill
description: "Does things

# Correct
---
name: my-skill
description: Does things
---

Error: "Invalid skill name"

Cause: Name has spaces or capitals

# Wrong
name: My Cool Skill

# Correct
name: my-cool-skill

Skill doesn't trigger

Symptom: Skill never loads automatically

Fix

Revise your description field. See The Description Field for good/bad examples.

Quick checklist

  • Is it too generic? ("Helps with projects" won't work)
  • Does it include trigger phrases users would actually say?
  • Does it mention relevant file types if applicable?

Debugging approach

Ask Claude: "When would you use the [skill name] skill?" Claude will quote the description back. Adjust based on what's missing.

Skill triggers too often

Symptom: Skill loads for unrelated queries

Solutions

  1. Add negative triggers
description: Advanced data analysis for CSV files. Use for statistical modeling, regression, clustering. Do NOT use for simple data exploration (use data-viz skill instead).
  1. Be more specific
# Too broad
description: Processes documents

# More specific
description: Processes PDF legal documents for contract review
  1. Clarify scope
description: PayFlow payment processing for e-commerce. Use specifically for online payment workflows, not for general financial queries.

MCP connection issues

Symptom: Skill loads but MCP calls fail

Checklist

  1. Verify MCP server is connected
    • Claude.ai: Settings > Extensions > [Your Service]
    • Should show "Connected" status
  2. Check authentication
    • API keys valid and not expired
    • Proper permissions/scopes granted
    • OAuth tokens refreshed
  3. Test MCP independently
    • Ask Claude to call MCP directly (without skill)
    • "Use [Service] MCP to fetch my projects"
    • If this fails, issue is MCP not skill
  4. Verify tool names
    • Skill references correct MCP tool names
    • Check MCP server documentation
    • Tool names are case-sensitive

Instructions not followed

Symptom: Skill loads but Claude doesn't follow instructions

Common causes

  1. Instructions too verbose
    • Keep instructions concise
    • Use bullet points and numbered lists
    • Move detailed reference to separate files
  2. Instructions buried
    • Put critical instructions at the top
    • Use ## Important or ## Critical headers
    • Repeat key points if needed
  3. Ambiguous language
# Bad
Make sure to validate things properly

# Good
CRITICAL: Before calling create_project, verify:
- Project name is non-empty
- At least one team member assigned
- Start date is not in the past

Advanced technique: For critical validations, consider bundling a script that performs the checks programmatically rather than relying on language instructions. Code is deterministic; language interpretation isn't. See the Office skills (opens in new tab) for examples of this pattern.

  1. Model "laziness" Add explicit encouragement:
## Performance Notes
- Take your time to do this thoroughly
- Quality is more important than speed
- Do not skip validation steps

Note: Adding this to user prompts is more effective than in SKILL.md

Large context issues

Symptom: Skill seems slow or responses degraded

Causes

  • Skill content too large
  • Too many skills enabled simultaneously
  • All content loaded instead of progressive disclosure

Solutions

  1. Optimize SKILL.md size
    • Move detailed docs to references/
    • Link to references instead of inline
    • Keep SKILL.md under 5,000 words
  2. Reduce enabled skills
    • Evaluate if you have more than 20 - 50 skills enabled simultaneously
    • Recommend selective enablement
    • Consider skill "packs" for related capabilities