Chapter 03

Planning and design

Chapter 03
25 min remaining

Start with use cases

Before writing any code, identify 2-3 concrete use cases your skill should enable.

Good use case definition

Use Case: Project Sprint Planning
Trigger: User says "help me plan this sprint" or "create sprint tasks"
Steps:
1. Fetch current project status from Linear (via MCP)
2. Analyze team velocity and capacity
3. Suggest task prioritization
4. Create tasks in Linear with proper labels and estimates
Result: Fully planned sprint with tasks created

Ask yourself

  • What does a user want to accomplish?
  • What multi-step workflows does this require?
  • Which tools are needed (built-in or MCP)?
  • What domain knowledge or best practices should be embedded?

Common skill use case categories

At Anthropic, we've observed three common use cases:

Category 1: Document & asset creation

Used for: Creating consistent, high-quality output including documents, presentations, apps, designs, code, etc.

Real example: frontend-design skill (opens in new tab) (also see skills for docx, pptx, xlsx, and ppt (opens in new tab))

"Create distinctive, production-grade frontend interfaces with high design quality. Use when building web components, pages, artifacts, posters, or applications."

Key techniques

  • Embedded style guides and brand standards
  • Template structures for consistent output
  • Quality checklists before finalizing
  • No external tools required - uses Claude's built-in capabilities

Category 2: Workflow automation

Used for: Multi-step processes that benefit from consistent methodology, including coordination across multiple MCP servers.

Real example: skill-creator skill (opens in new tab)

"Interactive guide for creating new skills. Walks the user through use case definition, frontmatter generation, instruction writing, and validation."

Key techniques

  • Step-by-step workflow with validation gates
  • Templates for common structures
  • Built-in review and improvement suggestions
  • Iterative refinement loops

Category 3: MCP enhancement

Used for: Workflow guidance to enhance the tool access an MCP server provides.

Real example: sentry-code-review skill (from Sentry) (opens in new tab)

"Automatically analyzes and fixes detected bugs in GitHub Pull Requests using Sentry's error monitoring data via their MCP server."

Key techniques

  • Coordinates multiple MCP calls in sequence
  • Embeds domain expertise
  • Provides context users would otherwise need to specify
  • Error handling for common MCP issues

Define success criteria

How will you know your skill is working?

These are aspirational targets - rough benchmarks rather than precise thresholds. Aim for rigor but accept that there will be an element of vibes-based assessment. We are actively developing more robust measurement guidance and tooling.

Quantitative metrics

  • Skill triggers on 90% of relevant queries
    • How to measure: Run 10-20 test queries that should trigger your skill. Track how many times it loads automatically vs. requires explicit invocation.
  • Completes workflow in X tool calls
    • How to measure: Compare the same task with and without the skill enabled. Count tool calls and total tokens consumed.
  • 0 failed API calls per workflow
    • How to measure: Monitor MCP server logs during test runs. Track retry rates and error codes.

Qualitative metrics

  • Users don't need to prompt Claude about next steps
    • How to assess: During testing, note how often you need to redirect or clarify. Ask beta users for feedback.
  • Workflows complete without user correction
    • How to assess: Run the same request 3-5 times. Compare outputs for structural consistency and quality.
  • Consistent results across sessions
    • How to assess: Can a new user accomplish the task on first try with minimal guidance?

Technical requirements

File structure

your-skill-name/
├── SKILL.md              # Required - main skill file
├── scripts/              # Optional - executable code
│   ├── process_data.py   # Example
│   └── validate.sh       # Example
├── references/           # Optional - documentation
│   ├── api-guide.md      # Example
│   └── examples/         # Example
└── assets/               # Optional - templates, etc.
    └── report-template.md # Example

Critical rules

SKILL.md naming

  • Must be exactly SKILL.md (case-sensitive)
  • No variations accepted (SKILL.MD, skill.md, etc.)

Skill folder naming

  • Use kebab-case: notion-project-setup ✅
  • No spaces: Notion Project Setup ❌
  • No underscores: notion_project_setup ❌
  • No capitals: NotionProjectSetup ❌

No README.md

  • Don't include a README.md inside your skill folder
  • All documentation goes in SKILL.md or references/
  • Note: when distributing via GitHub, you'll still want a repo-level README for human users — see Distribution and Sharing.

YAML frontmatter: the most important part

The YAML frontmatter is how Claude decides whether to load your skill. Get this right.

Minimal required format

---
name: your-skill-name
description: What it does. Use when user asks to [specific phrases].
---

That's all you need to start.

Field requirements

name (required)

  • kebab-case only
  • No spaces or capitals
  • Should match folder name

description (required)

  • MUST include BOTH:
    • What the skill does
    • When to use it (trigger conditions)
  • Under 1024 characters
  • No XML tags (< or >)
  • Include specific tasks users might say
  • Mention file types if relevant

license (optional)

  • Use if making skill open source
  • Common: MIT, Apache-2.0

compatibility (optional)

  • 1-500 characters
  • Indicates environment requirements: e.g. intended product, required system packages, network access needs, etc.

metadata (optional)

  • Any custom key-value pairs
  • Suggested: author, version, mcp-server

Example:

metadata:
  author: ProjectHub
  version: 1.0.0
  mcp-server: projecthub

Security restrictions

Forbidden in frontmatter

  • XML angle brackets (< >)
  • Skills with "claude" or "anthropic" in name (reserved)

Why: Frontmatter appears in Claude's system prompt. Malicious content could inject instructions.

Writing effective skills

The description field

According to Anthropic's engineering blog (opens in new tab): "This metadata...provides just enough information for Claude to know when each skill should be used without loading all of it into context." This is the first level of progressive disclosure.

Structure

[What it does] + [When to use it] + [Key capabilities]

Examples of good descriptions

# Good - specific and actionable
description: Analyzes Figma design files and generates developer handoff documentation. Use when user uploads .fig files, asks for "design specs", "component documentation", or "design-to-code handoff".

# Good - includes trigger phrases
description: Manages Linear project workflows including sprint planning, task creation, and status tracking. Use when user mentions "sprint", "Linear tasks", "project planning", or asks to "create tickets".

# Good - clear value proposition
description: End-to-end customer onboarding workflow for PayFlow. Handles account creation, payment setup, and subscription management. Use when user says "onboard new customer", "set up subscription", or "create PayFlow account".

Examples of bad descriptions

# Too vague
description: Helps with projects.

# Missing triggers
description: Creates sophisticated multi-page documentation systems.

# Too technical, no user triggers
description: Implements the Project entity model with hierarchical relationships.

Writing the main instructions

After the frontmatter, write the actual instructions in Markdown.

Recommended structure

Adapt this template for your skill. Replace bracketed sections with your specific content.

---
name: your-skill
description: [...]
---

# Your Skill Name

## Instructions

### Step 1: [First Major Step]
Clear explanation of what happens.

Example:
```bash
python scripts/fetch_data.py --project-id PROJECT_ID
```
Expected output: [describe what success looks like]

(Add more steps as needed)

## Examples

### Example 1: [common scenario]
User says: "Set up a new marketing campaign"

Actions:
1. Fetch existing campaigns via MCP
2. Create new campaign with provided parameters

Result: Campaign created with confirmation link

(Add more examples as needed)

## Troubleshooting

### Error: [Common error message]
Cause: [Why it happens]
Solution: [How to fix]

(Add more error cases as needed)

Best practices for instructions

Be specific and actionable

✅ Good:

Run `python scripts/validate.py --input {filename}` to check data format.
If validation fails, common issues include:
- Missing required fields (add them to the CSV)
- Invalid date formats (use YYYY-MM-DD)

❌ Bad:

Validate the data before proceeding.

Include error handling

## Common Issues

### MCP Connection Failed
If you see "Connection refused":
1. Verify MCP server is running: Check Settings > Extensions
2. Confirm API key is valid
3. Try reconnecting: Settings > Extensions > [Your Service] > Reconnect

Reference bundled resources clearly

Before writing queries, consult `references/api-patterns.md` for:
- Rate limiting guidance
- Pagination patterns
- Error codes and handling

Use progressive disclosure

Keep SKILL.md focused on core instructions. Move detailed documentation to references/ and link to it. (See Core Design Principles (opens in new tab) for how the three-level system works.)